# Claude Managed Agents cookbooks

Claude Managed Agents is Anthropic's hosted runtime for stateful, tool-using
agents. You define an agent and a sandboxed environment once, then run
them in sessions that persist files, tool state, and conversation
across turns. These tutorials show it end to end.

## MongoDB on Managed Agents

Want to give an agent a real database — for retrieval, graph traversal, and as
its system of record?
**[`CMA_with_mongodb_atlas.ipynb`](CMA_with_mongodb_atlas.ipynb)**
is the consolidated cookbook: three ways to connect MongoDB to a CMA agent (and
where the credential lives on each path), the four retrieval patterns
(vector / full-text / hybrid / graph) as liftable building blocks, and an
end-to-end human-in-the-loop fraud-review agent with Atlas as the system of
record and audit backbone.

## Applied cookbooks

- **[data_analyst_agent.ipynb](data_analyst_agent.ipynb)** builds an
  analyst that turns a CSV into a narrative HTML report using pandas
  and plotly. You'll configure an environment and agent, mount a
  dataset, stream the run, and retrieve the generated artifacts.
- **[slack_data_bot.ipynb](slack_data_bot.ipynb)** wraps that agent in
  a Slack bot. Mention it with a CSV to get the report in-thread;
  replies continue the same session.
- **[sre_incident_responder.ipynb](sre_incident_responder.ipynb)** puts
  Managed Agents on the on-call path: a pager alert starts a session,
  the agent investigates and opens a PR, then pauses for human
  approval before merging. You'll wire the alert webhook, attach a
  Skill and custom tools, and review the full run in the Console.
- **[CMA_agent_security_review.ipynb](CMA_agent_security_review.ipynb)**
  builds a review system for finished agent sessions. You'll describe
  each agent's limits, turn Managed Agents, Messages API or Agent SDK
  logs into transcripts, have Claude review each session in a dynamic workflow,
  and get a ranked report with quoted evidence.
- **[CMA_dreaming_with_a_dynamic_workflow.ipynb](CMA_dreaming_with_a_dynamic_workflow.ipynb)**
  builds a small working dream. You'll export an agent's finished
  sessions as transcripts, have a dynamic workflow distill them into a
  wiki-style memory store that future sessions mount read-only, and
  run it every night from cron.
- **[CMA_review_pull_requests.ipynb](CMA_review_pull_requests.ipynb)**
  finds, proves and fixes the bugs in a pull request. You'll give each
  step its own agent with only the built-in tools it needs, mount both
  versions of the code as session resources, cap each session with a
  budget, and prove each bug through a custom tool that your code
  answers with a clean test run. The Agent SDK version is
  [pr_review_crew.ipynb](../claude_agent_sdk/pr_review_crew/pr_review_crew.ipynb),
  and the full app is in
  [claude-quickstarts](https://github.com/anthropics/claude-quickstarts/tree/main/pr-review-crew).

## Guided tutorials

End-to-end tutorials that teach the Managed Agents API surface
through realistic workflows. There's no strict reading order,
but `CMA_iterate_fix_failing_tests.ipynb` is a good entry point,
it introduces every API shape the others build on.

| Notebook | What it teaches |
| --- | --- |
| [`CMA_iterate_fix_failing_tests.ipynb`](CMA_iterate_fix_failing_tests.ipynb) | Do → observe → fix loop on a failing test suite. The entry-point notebook: introduces agent / environment / session, file mounts, and the streaming event loop through the lens of getting a buggy package to green. |
| [`CMA_orchestrate_issue_to_pr.ipynb`](CMA_orchestrate_issue_to_pr.ipynb) | Issue → fix → PR → CI → review → merge through a mock `gh` CLI. Multi-turn steering, mid-chain recovery from a CI failure and a review comment. Sidebar shows how to swap the file mount for a `github_repository` resource against a real repo. |
| [`CMA_explore_unfamiliar_codebase.ipynb`](CMA_explore_unfamiliar_codebase.ipynb) | Grounding in an unfamiliar codebase, with a planted stale-doc trap. Sidebar shows how to add resources to a running session via `sessions.resources.add`. |
| [`CMA_gate_human_in_the_loop.ipynb`](CMA_gate_human_in_the_loop.ipynb) | Human-in-the-loop expense approval via custom-tool `decide()` / `escalate()`. Covers the custom-tool round-trip pattern, the `requires_action` idle bounce, and parallel-tool-call dedupe. |
| [`CMA_with_mongodb_atlas.ipynb`](CMA_with_mongodb_atlas.ipynb) | **MongoDB Atlas** end to end: three connection paths (host-side custom tool, self-hosted sandbox, self-hosted MCP), the four retrieval patterns (vector / full-text / RRF hybrid / `$graphLookup`), and a human-in-the-loop fraud-review agent that records decisions and an append-only audit trail in the same cluster. Pauses on risky cases via the `requires_action` gate; shows an auto-resolving gate for CI and the webhook handoff for production. |
| [`CMA_prompt_versioning_and_rollback.ipynb`](CMA_prompt_versioning_and_rollback.ipynb) | Server-side prompt versioning: create v1, evaluate against a labelled test set, ship v2, detect a regression, roll back by pinning sessions to version 1. Covers `agents.update`, version pinning on `sessions.create`, and where the review gate moves when prompts are not code. |
| [`CMA_operate_in_production.ipynb`](CMA_operate_in_production.ipynb) | Production setup: MCP toolsets, vaults for per-end-user credentials, the `session.status_idled` and `session.budget_reached` webhook patterns for HITL and cost supervision without long-lived connections, `inference_geo` pinning for residency, and the resource lifecycle CRUD verbs. |
| [`CMA_remember_user_preferences.ipynb`](CMA_remember_user_preferences.ipynb) | Memory stores: a shopping agent that learns a customer's preferences in one session and recalls them in the next. Covers `memory_stores.create`, the `resources` attachment with per-attachment `instructions`, inspecting and seeding memories from your own application, and combining a per-customer read-write store with a brand-wide read-only store. |
| [`CMA_coordinate_specialist_team.ipynb`](CMA_coordinate_specialist_team.ipynb) | Heterogeneous team via the `multiagent` coordinator config: a coordinator runs three specialists (web-search researcher, file-reading librarian, rules-based pricer) with scoped toolsets to assemble a sales proposal. Covers the `multiagent` field, the `thread_created` / `thread_message_received` event types, why per-role tool scoping matters, and an `advisor` roster entry the coordinator consults before writing. |
| [`CMA_watch_subagents_live.ipynb`](CMA_watch_subagents_live.ipynb) | A curriculum-planning team you can watch in real time. Covers per-thread `event_deltas` so subagent text streams live, `initial_events` on session create, per-agent model `effort` as a cost lever, and versionless `agents.update`. Builds on the coordinate-specialist-team shapes. |
| [`CMA_plan_big_execute_small.ipynb`](CMA_plan_big_execute_small.ipynb) | Orchestrator-pattern economics: a frontier orchestrator delegates the token-heavy web reading to cheap parallel workers, measured against a rigor-matched solo-frontier control with per-thread `usage.list_cost` metering and a session `budget` as the fan-out guardrail. |
| [`CMA_verify_with_outcome_grader.ipynb`](CMA_verify_with_outcome_grader.ipynb) | Build a grade-and-revise loop with Outcomes: a writer drafts a cited research brief, a stateless grader fetches every URL and checks every quote against a rubric, and feedback drives revisions until the brief passes. Covers `user.define_outcome`, the `span.outcome_evaluation_*` events, and how to write a rubric the grader can act on. |
| [`CMA_consult_an_advisor.ipynb`](CMA_consult_an_advisor.ipynb) | A mid-tier working agent that consults a stronger model mid-turn via an `advisor` roster entry. Covers the `{"type": "advisor"}` entry in `multiagent.agents`, the `anthropic.advisor` thread lifecycle on the primary stream, per-consultation cost from the advisor thread's `usage`, and the redacted delivery arm. |
| [`CMA_cap_session_spend.ipynb`](CMA_cap_session_spend.ipynb) | Enforced spend ceiling on one session. Covers the `budget` field on `sessions.create`, the `session.usage` snapshot events and `usage.list_cost`, the `budget_reached` pause, and raising, lowering, and removing the cap with `sessions.update`. |
| [`CMA_use_skills_from_a_repo.ipynb`](CMA_use_skills_from_a_repo.ipynb) | Skills discovered from a mounted repository's root `.claude/skills/` at session start, with no `skills` field on the agent. Covers the layout the scanner expects, the read-then-follow protocol, and the lifecycle rules (skill cap, single scan, lazy nested discovery). |
| [`CMA_pin_inference_geo.ipynb`](CMA_pin_inference_geo.ipynb) | Data residency on the agent definition: `model.inference_geo` pinning, where the pin is enforced, its interplay with the workspace `allowed_inference_geos` policy, and a one-session geography override with `agent_with_overrides`. |
| [`CMA_agent_security_review.ipynb`](CMA_agent_security_review.ipynb) | After-the-fact security review of finished agent sessions. Describe what each agent may do, turn Managed Agents sessions, Messages API logs or Agent SDK logs into transcripts, flag what looks off with rules in code, then have Claude review each session in a dynamic workflow whose custom tool calls your code checks, and act on a ranked report with quoted evidence. Parts 1 and 2 run offline. |

The streaming event loop is walked through line by line in the
iterate notebook and then factored into
`utilities.stream_until_end_turn` so the other notebooks can
import it instead of repeating the `match ev.type:` block. The
gate notebook and the MongoDB cookbook are the exceptions: they keep
the loop inline because custom-tool agents need to handle
`requires_action` idle bounces in addition to `end_turn`, which
the helper doesn't cover.

## Getting started

Set `ANTHROPIC_API_KEY` in your environment, then open
`data_analyst_agent.ipynb` in Jupyter and run the cells top to
bottom. Each notebook installs its own dependencies and prompts
for any credentials it needs. The orchestrate-to-PR sidebar in
`CMA_orchestrate_issue_to_pr.ipynb`, the vault-backed MCP example
in `CMA_operate_in_production.ipynb`, and
`CMA_use_skills_from_a_repo.ipynb` additionally need `GITHUB_TOKEN`
set (a fine-grained PAT with public-repo read is enough). The
MongoDB cookbook in `CMA_with_mongodb_atlas.ipynb` additionally
needs `MONGO_URI` set to an Atlas SRV connection string (an M0
free cluster works); a provider key — `MDB_ATLAS_API_KEY` or
`VOYAGE_API_KEY` — is optional and only enables the
live-embedding and reranker paths.

All cookbook fixture data — input CSVs and supporting assets for
the applied cookbooks, plus the planted-trap fixtures the guided
tutorials read from — lives under `example_data/`. See
[`example_data/OVERVIEW.md`](example_data/OVERVIEW.md) for the
directory map.

## Runnable apps

This directory holds notebooks. Full apps built on Managed Agents, such as
the Slack and Linear bots, the Sentry triage agent, the road trip planner,
the MCP server, and the self-hosted sandbox variants that used to live here,
are in
[claude-quickstarts/managed-agents](https://github.com/anthropics/claude-quickstarts/tree/main/managed-agents).
